# Knowledge Work Plugins

> [!IMPORTANT]
> **This repository only hosts Anthropic's own plugins.** `.claude-plugin/marketplace.json` is not the list of all Claude plugins. Find plugins at [claude.ai/plugins](https://claude.ai/plugins) and submit yours at [claude.ai/directory/manage](https://claude.ai/directory/manage). Pull requests here are not actively maintained.

Plugins that turn Claude into a specialist for your role, team, and company. Built for [Claude Cowork](https://claude.com/product/cowork), also compatible with [Claude Code](https://claude.com/product/claude-code).

## Why Plugins

Cowork lets you set the goal and Claude delivers finished, professional work. Plugins let you go further: tell Claude how you like work done, which tools and data to pull from, how to handle critical workflows, and what slash commands to expose — so your team gets better and more consistent outcomes.

Each plugin bundles the skills, connectors, slash commands, and sub-agents for a specific job function. Out of the box, they give Claude a strong starting point for helping anyone in that role. The real power comes when you customize them for your company — your tools, your terminology, your processes — so Claude works like it was built for your team.

## Plugin Marketplace

We're open-sourcing 11 plugins built and inspired by our own work:

| Plugin | How it helps | Connectors |
|--------|-------------|------------|
| **[productivity](./productivity)** | Manage tasks, calendars, daily workflows, and personal context so you spend less time repeating yourself. | Slack, Notion, Asana, Linear, Jira, Monday, ClickUp, Microsoft 365 |
| **[sales](./sales)** | Research prospects, prep for calls, review your pipeline, draft outreach, and build competitive battlecards. | Slack, HubSpot, Close, Clay, ZoomInfo, Notion, Jira, Fireflies, Microsoft 365 |
| **[customer-support](./customer-support)** | Triage tickets, draft responses, package escalations, research customer context, and turn resolved issues into knowledge base articles. | Slack, Intercom, HubSpot, Guru, Jira, Notion, Microsoft 365 |
| **[product-management](./product-management)** | Write specs, plan roadmaps, synthesize user research, keep stakeholders updated, and track the competitive landscape. | Slack, Linear, Asana, Monday, ClickUp, Jira, Notion, Figma, Amplitude, Pendo, Intercom, Fireflies |
| **[marketing](./marketing)** | Draft content, plan campaigns, enforce brand voice, brief on competitors, and report on performance across channels. | Slack, Canva, Figma, HubSpot, Amplitude, Notion, Ahrefs, SimilarWeb, Klaviyo |
| **[legal](./legal)** | Review contracts, triage NDAs, navigate compliance, assess risk, prep for meetings, and draft templated responses. | Slack, Box, Egnyte, Jira, Microsoft 365 |
| **[finance](./finance)** | Prep journal entries, reconcile accounts, generate financial statements, analyze variances, manage close, and support audits. | Snowflake, Databricks, BigQuery, Slack, Microsoft 365 |
| **[data](./data)** | Query, visualize, and interpret datasets — write SQL, run statistical analysis, build dashboards, and validate your work before sharing. | Snowflake, Databricks, BigQuery, Definite, Hex, Amplitude, Jira |
| **[enterprise-search](./enterprise-search)** | Find anything across email, chat, docs, and wikis — one query across all your company's tools. | Slack, Notion, Guru, Jira, Asana, Microsoft 365 |
| **[bio-research](./bio-research)** | Connect to preclinical research tools and databases (literature search, genomics analysis, target prioritization) to accelerate early-stage life sciences R&D. | PubMed, BioRender, bioRxiv, ClinicalTrials.gov, ChEMBL, Synapse, Wiley, Owkin, Open Targets, Benchling |
| **[cowork-plugin-management](./cowork-plugin-management)** | Create new plugins or customize existing ones for your organization's specific tools and workflows. | — |

Install these directly from Cowork, browse the full collection here on GitHub, or build your own.

## Getting Started

### Cowork

Install plugins from [claude.com/plugins](https://claude.com/plugins/).

### Claude Code

```bash
# Add the marketplace first
claude plugin marketplace add anthropics/knowledge-work-plugins

# Then install a specific plugin
claude plugin install sales@knowledge-work-plugins
```

Once installed, plugins activate automatically. Skills fire when relevant, and slash commands are available in your session (e.g., `/sales:call-prep`, `/data:write-query`).

## How Plugins Work

Every plugin follows the same structure:

```
plugin-name/
├── .claude-plugin/plugin.json   # Manifest
├── .mcp.json                    # Tool connections
├── commands/                    # Slash commands you invoke explicitly
└── skills/                      # Domain knowledge Claude draws on automatically
```

- **Skills** encode the domain expertise, best practices, and step-by-step workflows Claude needs to give you useful help. Claude draws on them automatically when relevant.
- **Commands** are explicit actions you trigger (e.g., `/finance:reconciliation`, `/product-management:write-spec`).
- **Connectors** wire Claude to the external tools your role depends on — CRMs, project trackers, data warehouses, design tools, and more — via [MCP servers](https://modelcontextprotocol.io/).

Every component is file-based — markdown and JSON, no code, no infrastructure, no build steps.

## Making Them Yours

These plugins are generic starting points. They become much more useful when you customize them for how your company actually works:

- **Swap connectors** — Edit `.mcp.json` to point at your specific tool stack.
- **Add company context** — Drop your terminology, org structure, and processes into skill files so Claude understands your world.
- **Adjust workflows** — Modify skill instructions to match how your team actually does things, not how a textbook says to.
- **Build new plugins** — Use the `cowork-plugin-management` plugin or follow the structure above to create plugins for roles and workflows we haven't covered yet.

As your team builds and shares plugins, Claude becomes a cross-functional expert. The context you define gets baked into every relevant interaction, so leaders and admins can spend less time enforcing processes and more time improving them.

## Contributing

Pull requests to this repository are not actively maintained. To publish your own plugin, submit it at [claude.ai/directory/manage](https://claude.ai/directory/manage).
